# Add a connector that isn't in the directory
Source: https://claude.com/docs/connectors/custom/add-unlisted

Connect Claude to an MCP server that isn't in the Connectors Directory, by its URL or as a local desktop extension.

You can connect Claude to a [Model Context Protocol (MCP)](/docs/connectors/building/mcp) server that isn't listed in the [Connectors Directory](/docs/connectors/directory). You add a remote server by its URL as a custom connector. In Claude Desktop, you can also use a desktop extension, which runs the server on your own computer.

This page is for people adding a connector to their own Claude and for Team and Enterprise Owners adding one for their organization.

> [!NOTE]
>
> * If you want a service that's already in the directory, see the [Connectors Directory](/docs/connectors/directory) and connect it from there
> * If you're building the server yourself, see [Build an MCP server for Claude](/docs/connectors/building/index)
> * If your server runs inside your private network, see [MCP tunnels](https://platform.claude.com/docs/en/agents-and-tools/mcp-tunnels/overview)

If you have a server URL, go to [Add a connector by URL](#add-a-connector-by-url). If you have a desktop extension, go to [Install a local connector in the desktop app](#install-a-local-connector-in-the-desktop-app).

## Choose a URL or a local install

A connector by URL suits internet-hosted services and public APIs. A desktop extension suits access to local files or tools, sensitive enterprise data, and work that needs offline capability.

| You have | Use | Works in |
| - | - | - |
| The URL of a remote MCP server | [Add a connector by URL](#add-a-connector-by-url) | [Free, Pro, Max, Ultra, Team, and Enterprise plans](https://claude.com/pricing) |
| A desktop extension | [Install a local connector in the desktop app](#install-a-local-connector-in-the-desktop-app) | The Claude desktop app, signed in to claude.ai |

## Add a connector by URL

You can add any third-party connector as a custom connector as long as you have the URL of its remote MCP server. On Team and Enterprise plans, an Owner adds the connector for the organization, and members then connect with their own account.

Claude connects to the server from Anthropic's infrastructure, so make sure that Claude can reach it from the public internet on port 443. If the server isn't open to the internet:

* **Server on your private network**: if you're on an Enterprise plan, see whether an [MCP tunnel](https://platform.claude.com/docs/en/agents-and-tools/mcp-tunnels/overview) fits
* **Server behind a firewall**: allow the outbound ranges on Anthropic's [IP addresses](https://platform.claude.com/docs/en/api/ip-addresses) page

> [!WARNING]
>
> Custom connectors allow connections to unverified services. Claude can access and perform actions within these services, so review [Security and privacy](#security-and-privacy) before you add one.

### On a Team or Enterprise plan

An Owner adds the connector for the organization. On Enterprise plans, a member whose custom role includes managing the organization's libraries can add it too. If you're a member without one of those roles, you can't add a custom connector yourself, so ask an Owner to add it.

#### Add the connector for the organization

Adding the connector in organization settings makes it appear in [members' lists of connectors](https://claude.ai/customize/connectors/yours), labeled as custom. To add it:

**1. Open organization connectors**

Go to [**Organization settings > Connectors**](https://claude.ai/admin-settings/connectors).

**2. Add a custom connector**

Select **Add** or **Add connector**, then the option that adds a custom connector. If Claude asks for the connector type, choose **Web**.

**3. Enter the server URL**

Enter the remote MCP server URL. If the dialog shows **Continue**, click it.

**4. Check the name and the sign-in settings**

Check the connector's name, or enter one. Choose how people sign in, and enter any credentials the server needs. Keep any option marked **Detected** unless the server's documentation says otherwise. See [Choose authentication settings](#choose-authentication-settings).

**5. Add the connector**

Click **Add**.

#### Connect as a member

Once an Owner has added the connector, each member finds it in their connectors:

**1. Open your connectors**

Go to [your connectors](https://claude.ai/customize/connectors/yours).

**2. Find the custom connector**

Find the connector that's labeled as custom.

**3. Connect**

If the connector shows **Connect**, click it, and sign in if the server asks you to.

### On a Free, Pro, Max, or Ultra plan

You add custom connectors to your own account. On the Free plan, you can add one custom connector.

**1. Open the Connectors directory**

Go to the [Connectors directory](https://claude.ai/customize/connectors).

**2. Add a custom connector**

Select **Add**, then **Add custom connector**.

**3. Enter the server URL**

Enter the remote MCP server URL, and a name if the dialog asks for one. Then click **Continue**.

**4. Check the name and the sign-in settings**

If the dialog shows a **Name** field, check the name, or enter one. If Claude can read the server's settings, it selects them and marks the sign-in choice **Detected**. Keep those options unless the server's documentation says otherwise, and enter any credentials the server needs. To learn what each option does, see [Choose authentication settings](#choose-authentication-settings).

**5. Add the connector**

Click **Add**.

**6. Connect**

If the connector shows **Connect**, click it, and sign in if the server asks you to.

### Choose authentication settings

The **Add custom connector** dialog has more than one form, and the forms name some of these settings differently. Where this section gives two names, use the one that your dialog shows.

For the server URL, enter the HTTPS address where the server accepts MCP requests, for example `https://mcp.example.com/mcp`.

Choose how people connect to the server:

* **OAuth** or **Sign in now**: each user signs in through the server's OAuth flow before using the connector
* **Sign in when needed**: Claude connects without credentials and prompts users to sign in when the server asks. If you don't see it as a choice, choose **OAuth** and turn it on in the three-dot menu under **Other options**
* **API key**: everyone who uses the connector shares the key that you enter, and Claude stores it as the connector's credential. If the dialog doesn't offer **API key**, choose **No sign-in** and add the key under **Request headers**
* **No sign-in**: anyone with access to the server URL can use the connector
* **Auto-connect**: where the dialog offers it, members connect without signing in themselves. You [set it up](https://support.claude.com/en/articles/15537633-auto-connect-your-organization-s-apps-to-claude) after you add the connector

For **OAuth client**, choose how Claude identifies itself to the server's authorization server. You see this setting unless you choose **API key** or **No sign-in**. Keep the option that Claude selected unless the server's documentation says otherwise.

* **Claude's OAuth client (CIMD)** or **Use Claude's published identity**: the recommended option. The server reads Claude's client details from a Client ID Metadata Document that Anthropic hosts. You set nothing up, and the server must support this method
* **Automatic registration (DCR)** or **Register automatically**: Claude registers OAuth clients with the server as users connect, using Dynamic Client Registration. This works with most servers and adds client registrations over time
* **Your own OAuth client** or **Use your own OAuth client**: enter a client ID you registered with the server. Leave the secret blank unless your authorization server requires one. See [Authentication for connectors](/docs/connectors/building/authentication)

To send other fixed headers on every request, use **Add extra header** or **Request headers**, whichever the dialog shows. See [Authenticate with request headers](#authenticate-with-request-headers).

If the dialog has **Advanced > Transport**, change it only if the server's documentation says to. A URL ending in `/sse` selects the older SSE transport.

#### Add the GitHub MCP server

The settings that work for GitHub's remote MCP server depend on which of its URLs you enter:

* **Base URL `https://api.githubcopilot.com/mcp/`**: you don't register an OAuth client. People sign in to GitHub through a client that Anthropic has already registered with GitHub
* **A toolset or read-only URL**, such as `https://api.githubcopilot.com/mcp/x/issues` or a GitHub MCP server URL ending in `/readonly`: these URLs need a GitHub App that you register yourself, entered with both its client ID and its client secret
* **Read-only tools without a GitHub App**: enter the base URL, then add a request header. Choose **Custom header** and enter `X-MCP-Readonly` as the name and `true` as the value, as described in [Authenticate with request headers](#authenticate-with-request-headers). GitHub's server then limits the connector to its read-only tools for everyone who uses it

To register the GitHub App for a toolset or read-only URL:

1. In GitHub's developer settings for your account or organization, [register a GitHub App](https://docs.github.com/en/apps/creating-github-apps/registering-a-github-app/registering-a-github-app) with `https://claude.ai/api/mcp/auth_callback` as its callback URL.
2. Generate a client secret for the App, and copy it along with the client ID.
3. Install the GitHub App on each GitHub organization or account whose repositories people need to reach. Installing it on an organization needs the approval of one of that organization's admins.
4. In the **Add custom connector** dialog, under **OAuth client**, choose the option for your own OAuth client and enter both the client ID and the client secret. GitHub doesn't issue a token without the secret, so a connector with only a client ID fails when people sign in.

To stop Claude from using write tools on a GitHub connector that's already added, each person can set those tools to **Blocked** under [**Tool permissions**](/docs/connectors/getting-started#manage-or-disconnect-a-connector) on the connector's page.

### Authenticate with request headers

If your MCP server authenticates with an API key, bearer token, or other fixed credential instead of OAuth, add it to the **Add custom connector** dialog as a request header. Claude stores each header value securely, doesn't show it again after you save, and sends it on every request to your server. Request headers are available on Free, Pro, Max, Ultra, Team, and Enterprise plans.

To find where to add a request header, look at how the dialog asks you to choose a sign-in:

* **A Sign-in method menu**: to send a key, choose **API key**, enter the key, and under **Send as**, choose the header Claude sends it in. For any other header, click **Add extra header** under **Other options**
* **Sign-in or Authentication choices, with API key chosen**: enter the key and choose the header Claude sends it in. Add any other headers under **Additional headers**
* **Sign-in or Authentication choices, with another option chosen**: add headers under **Request headers**. If **API key** is one of the choices, choosing **No sign-in** hides the headers

In a dialog with Sign-in or Authentication choices, if you don't see **Additional headers** or **Request headers**, open **Advanced**.

Request headers suit services that take one fixed credential, such as an internal tool or a service account. On a Team or Enterprise plan, everyone in the organization uses that credential. If each person needs to sign in with their own account, use OAuth instead.

You can also use request headers in addition to OAuth, including OAuth with your own pre-registered client credentials. Claude sends the headers on every request alongside the OAuth bearer token. Use this to verify where a request came from, to pass additional client metadata, or to work with tunnels and gateways that need their own routing header. On an OAuth connection you can't configure `Authorization` as a request header, because OAuth uses that header.

#### Add a request header

A request header holds a fixed credential, such as an API key, that Claude stores and sends on every request to your server. To add one where the dialog shows **Request headers**:

**1. Open Request headers**

In the **Add custom connector** dialog, open **Request headers**.

**2. Choose the header name**

Select a header name from the list, or choose **Custom header** to enter a different name. The list offers standard authentication and routing header names such as `authorization`, `x-api-key`, and `x-auth-token`, which every connector can use.

**3. Enter the value**

Enter the header value exactly as your server expects to receive it.

**4. Mark it required or optional**

Choose whether the header is **Required**. When a required header has no stored value at connection time, the connection fails. When an optional header has no value, Claude omits it from the request.

**5. Add more headers and save**

Repeat for any additional headers your server needs, then click **Add**. You can add up to four headers.

Anthropic reviews and approves each custom header name before Claude sends it to a third-party server. This review prevents connector configuration from being used to send arbitrary header names. If you enter a header name that isn't approved, Claude rejects the save with an error. To request approval for a custom header name, contact [Claude support](https://support.claude.com/en/articles/9015913-how-to-get-support).

#### Enter the full header value

Under **Request headers**, Claude sends the value exactly as you enter it. It doesn't add an authentication scheme or any other prefix. For an `Authorization` header, include the scheme in the value, as this table shows.

| You enter | Claude sends |
| - | - |
| `Bearer your-token` | `Authorization: Bearer your-token` |
| `your-token` | `Authorization: your-token` |

Most servers that use bearer tokens reject a value without the `Bearer ` scheme. If your server's documentation shows `Authorization: Bearer YOUR_TOKEN`, enter `Bearer ` followed by your token, including the space. The same applies to Basic authentication, where you enter `Basic ` followed by the base64-encoded credentials. Where the dialog shows **Send as**, **Authorization: Bearer** adds the `Bearer ` scheme, so enter the key alone. For Basic, choose **Authorization (no prefix)**.

### Turn connectors on or off in a chat

You can turn each connector on or off from a conversation. Click the **+** button in your chat interface and find the connector under **Connectors** or **Plugins**, then turn its toggle on or off. Outside a project, turning a connector off also turns it off in your new chats until you turn it back on.

### Remove a connector

Where you remove a custom connector depends on your plan:

* **Free, Pro, Max, and Ultra**: you remove the connector from your own account in [your connectors](https://claude.ai/customize/connectors/yours)
* **Team and Enterprise**: an Owner removes the organization's connector in **Organization settings > Connectors**, which removes it for everyone in the organization. On Enterprise plans, a member whose custom role includes managing the organization's libraries can remove it too

To remove a connector from your own account on a Free, Pro, Max, or Ultra plan:

**1. Open your connectors**

Go to [your connectors](https://claude.ai/customize/connectors/yours).

**2. Open the connector's menu**

Select the connector, then open its three-dot menu.

**3. Remove the connector**

Select **Remove**, then confirm.

To remove the organization's connector on a Team or Enterprise plan:

**1. Open organization connectors**

Go to [**Organization settings > Connectors**](https://claude.ai/admin-settings/connectors).

**2. Open the connector's menu**

Open the three-dot menu on the connector's row.

**3. Remove the connector**

Select the option that removes the connector, such as **Remove from your team** or **Remove from your organization**, then confirm.

You can't change authentication settings after you add a connector. That covers OAuth credentials and request headers. To change them, or to change the connector's URL, remove the connector and add it again with the new details. Members who signed in then need to reconnect.

## Install a local connector in the desktop app

A desktop extension is a local MCP server packaged with MCPB (MCP Bundles) that runs on your device inside Claude Desktop. Use one when Claude needs local tools without an internet dependency, or a custom integration with an internal tool.

You can install a desktop extension in the Claude desktop app when you're signed in to claude.ai. Your organization can turn extensions off or limit which ones you can install. When extensions are turned off, **Extensions** doesn't appear in settings.

To install an extension you have as a `.mcpb` file:

**1. Open the Extensions page**

In the Claude desktop app, go to **Settings > Desktop app** and select **Manage** next to **Extensions**. If your **Settings** menu has an **Extensions** row, select that row instead.

**2. Drag in the file**

Drag the `.mcpb` file onto the page. Claude opens a preview of the extension.

**3. Install**

Select **Install**, then confirm.

The extension then appears in the list on the **Extensions** page.

### Get a desktop extension from your organization

On Team and Enterprise plans, your organization can upload its own desktop extensions and limit which ones you can install. To install one that your organization uploaded:

**1. Open the extension directory**

In the Claude desktop app, go to **Settings > Desktop app**, select **Manage** next to **Extensions**, and then select **Browse extensions**. If your **Settings** menu has an **Extensions** row, select that row instead of **Desktop app** and **Manage**.

**2. Select the extension**

Select the extension your organization uploaded.

**3. Install it**

Select **Install**, and then confirm.

If an extension on your **Extensions** page shows **Disabled** and **Not allowed in your current organization.**, Claude Desktop turned it off. Ask an Owner to allow it or, if you installed it from an `.mcpb` file, to upload it and add it to the allowlist so that you can install it from the directory.

> [!NOTE]
>
> If you manage extensions for your organization, see [Manage desktop extensions for your organization](/docs/connectors/custom/desktop-extensions-admin).

### Build and package a desktop extension

If you're authoring the extension, follow [Build a desktop extension with MCPB](/docs/connectors/building/mcpb) and the [MCPB documentation](https://github.com/modelcontextprotocol/mcpb). You build your MCP server, bundle it with MCPB, test it locally, and then deploy it to your organization.

## Security and privacy

Some connectors in the directory are verified by Anthropic and others are community connectors, as [connector verification](/docs/connectors/verification) explains. A connector you add yourself connects Claude to an unverified service.

### Connectors you add by URL

A remote MCP server gives Claude tools that can read data from applications, create, modify, or delete data, and take actions on your behalf. Before you connect to one, take these precautions:

* Only connect to servers from trusted organizations
* Carefully review requested permission scopes during authentication
* Be aware of prompt injection risks. Claude has built-in protections
* Monitor for unexpected changes in tool behavior

While you use the connector, take these precautions:

* Monitor Claude's actions for unintended effects
* Review tool approval requests carefully
* Only click **Always allow** for trusted servers
* Turn off connectors you aren't using with the toggles in the chat **+** menu
* Block individual tools you don't need by selecting the connector in [your connectors](https://claude.ai/customize/connectors/yours) and setting the tool's permission to **Blocked**

### Desktop extensions

A desktop extension runs locally with your user permissions:

* It can access only what you can access
* It transmits no data unless the extension is explicitly designed to
* Enterprise organizations get full audit capability
* Administrators can revoke it

### Report a malicious server

Report malicious MCP servers to [Anthropic's Bug Bounty Program](https://www.anthropic.com/responsible-disclosure-policy).

## Next steps

* [Build an MCP server for Claude](/docs/connectors/building/index): build your own remote MCP server for any tool
* [Connector verification](/docs/connectors/verification): which directory connectors Anthropic verifies and which are community connectors
* [MCP in Claude Code](https://code.claude.com/docs/en/mcp-quickstart): add the same server to Claude Code from the command line