# Manage desktop extensions for your organization
Source: https://claude.com/docs/connectors/custom/desktop-extensions-admin

Upload desktop extensions for a Team or Enterprise organization, choose which extensions members can install, or block desktop extensions on their computers.

Desktop extensions run on your members' computers and can use files and tools there. Unless you limit them, members choose which extensions to install, so decide which ones you want to allow. On [Team and Enterprise plans](https://claude.com/pricing), you can give members the extensions your organization builds, limit them to a list, or turn extensions off. Each control has limits, so read [what happens to extensions members already have](#what-happens-to-extensions-members-already-have) before you rely on a list.

> [!NOTE]
>
> These cases are covered on other pages:
>
> * **Installing an extension on your own computer**: see [Install a local connector in the desktop app](/docs/connectors/custom/add-unlisted#install-a-local-connector-in-the-desktop-app)
> * **Building an extension**: see [Build a desktop extension with MCPB](/docs/connectors/building/mcpb)
> * **Running Claude Desktop on your own model provider**: see [MCP, plugins, skills, and hooks](/docs/third-party/claude-desktop/extensions)

## How you control desktop extensions

A desktop extension is a local [MCP](/docs/connectors/building/mcp) server, packaged as an `.mcpb` file, that a member installs in Claude Desktop. You can use these controls together:

| Control | What it does for you | Who sets it |
| - | - | - |
| [Upload](#upload-an-extension-for-your-organization) | Members can install your extension from the directory in Claude Desktop | An Owner, or on Enterprise plans a member whose custom role sets **Libraries** to **Can manage** |
| [Allowlist](#limit-which-extensions-members-can-install) | Members can install the extensions on your list | An Owner, or on Enterprise plans a member whose custom role has **Owner access**, turns it on |
| [Block all](#block-all-desktop-extensions) (Enterprise, beta) | Extensions stop working for accounts in your organization | An Owner, or a member whose custom role has **Owner access** |
| [Device keys](#set-device-keys-for-desktop-extensions) | Extensions or the directory are off on a computer, or members can't install unsigned extensions there | An IT administrator |

For example, your company builds an extension that looks up orders in an internal database, and you don't want members to install any other extension. You upload yours, add it to the allowlist, and turn on the allowlist. Members then install it from the directory.

## Upload an extension for your organization

When you upload an extension, Claude adds it to your organization's connectors. Members then install it themselves. An extension you upload is only for your organization, and the `name` in its `manifest.json` needs to be unique. To upload an extension:

**1. Open organization connectors**

Go to [**Organization settings > Connectors**](https://claude.ai/admin-settings/connectors) or **Organization settings > Plugins > Connectors**.

**2. Start the upload**

If the **Allowed extensions** row has **Upload desktop extension** beside **Add desktop extensions**, select it. Otherwise, select **Add**, then **Custom**, and then **Desktop**.

**3. Choose the file**

Select the `.mcpb` or `.dxt` file. Claude shows **Extension uploaded.**

While the [allowlist](#limit-which-extensions-members-can-install) is off, members can find your extension in the directory. If the allowlist is on, add your extension to it:

**1. Open the extension's details**

In [**Organization settings > Connectors**](https://claude.ai/admin-settings/connectors), open the three-dot menu on the extension's row and select **See details**.

**2. Add it to the allowlist**

Select **Add to your team**. Claude shows **Extension added to allowlist.**

Send members the steps in [Get a desktop extension from your organization](/docs/connectors/custom/add-unlisted#get-a-desktop-extension-from-your-organization).

### Update or delete your extension

In [**Organization settings > Connectors**](https://claude.ai/admin-settings/connectors), open the three-dot menu on the extension's row and choose one of these:

* **Upload new version**: choose a file whose `manifest.json` has a higher `version` and the same `name`. For members who installed it from the directory, Claude Desktop downloads the update and asks whether they want it when they next open the app
* **Delete**: remove the extension from your organization, and then confirm. Copies that members installed stay on their computers and keep running while the allowlist is off

## Limit which extensions members can install

With the allowlist on, members can install the extensions on your list from the directory. They can't install other extensions from the directory, or any extension from an `.mcpb` file, so upload the ones your organization builds. Build your list before you turn on the allowlist, so that members keep the extensions they need.

The allowlist is off by default, unless your organization's configuration turns it on. To build your list and turn on the allowlist:

**1. Find the allowlist**

Go to [**Organization settings > Connectors**](https://claude.ai/admin-settings/connectors) and find **Allowed extensions**. It's under **Desktop extension allowlist** or, on some Enterprise plans, **Claude Desktop**.

**2. Build the list**

Select **Add desktop extensions**, select an extension, and then select **Add to your team**. Repeat for each extension you want to allow, including the ones you uploaded.

**3. Turn on the allowlist**

Turn on the **Limit the desktop extensions that your team can install on their desktop.** toggle. Claude shows **Allowlist enabled.**

On Enterprise plans, a member whose custom role sets **Libraries** to **Can manage** can change the list but not the toggle.

To undo either choice, do one of these in [**Organization settings > Connectors**](https://claude.ai/admin-settings/connectors):

* **Take an extension off your list**: open the three-dot menu on its row and select **Remove from allowlist**. For an extension you uploaded, select **See details** first
* **Let members install any extension again**: turn off the **Limit the desktop extensions that your team can install on their desktop.** toggle

### What happens to extensions members already have

With the allowlist on, Claude Desktop checks installed extensions against your list:

* **On your list, installed from the directory**: they keep working while Claude Desktop can check them with claude.ai
* **Installed from the directory and not on your list, or installed from an `.mcpb` file**: Claude Desktop turns them off. The member sees an **Extensions Disabled** dialog, and the extension shows **Disabled** and **Not allowed in your current organization.**

If you add an extension to your list later, members can use it from the directory. For extensions that members already have:

* **Installed from the directory**: if Claude Desktop turned off the extension, it turns back on the next time Claude Desktop checks the allowlist, and the member doesn't need to reinstall it
* **Installed from an `.mcpb` file**: the member needs to install it again from the directory

> [!NOTE]
>
> Don't rely on the allowlist alone to control what runs on a computer. To turn extensions off on a computer, [set a device key](#set-device-keys-for-desktop-extensions).

Note that the allowlist does not guard against individuals tampering with local MCP file contents after installation.

## Block all desktop extensions

On Enterprise plans, you can turn off extensions for your members, including the ones on your list. This control is in beta and needs Claude Desktop 4.29.0 or later. To block all extensions:

**1. Turn on the allowlist**

Go to [**Organization settings > Connectors**](https://claude.ai/admin-settings/connectors) and turn on the **Limit the desktop extensions that your team can install on their desktop.** toggle. Extensions that members installed from the directory and that aren't on your list, and any they installed from an `.mcpb` file, turn off the next time Claude Desktop checks the list.

**2. Block all extensions**

Select **Block all desktop extensions**. In the **Block all desktop extensions?** dialog, select **Block all**.

When Claude Desktop next gets this setting, installed extensions stop working and the extension directory is hidden.

> [!NOTE]
>
> This choice follows the account, so someone who signs in with a personal account on the same computer isn't blocked. To block extensions for every account on a computer, [set a device key](#set-device-keys-for-desktop-extensions). If you already set `isDesktopExtensionEnabled` there, that key decides whether extensions work, even when its value is `true`. The directory stays hidden unless you also set `isDesktopExtensionDirectoryEnabled` to `true`.

To allow extensions again, do one of these in [**Organization settings > Connectors**](https://claude.ai/admin-settings/connectors):

* **The ones on your list**: select **Allow only the extensions on the list**
* **Any extension**: turn off the **Limit the desktop extensions that your team can install on their desktop.** toggle and, in the **Allow any desktop extension?** dialog, select **Allow any extension**

## Set device keys for desktop extensions

A device key is a setting that your device management tool installs on a computer, in a configuration profile on macOS or under `HKEY_LOCAL_MACHINE` in the registry on Windows. It applies on that computer whichever account signs in. A key that turns off extensions or the directory takes priority over your organization settings. You can set these keys:

| Key | Value | What members see |
| :- | :- | :- |
| `isDesktopExtensionEnabled` | `false` | Installed extensions stop loading, and members can't install new ones |
| `isDesktopExtensionDirectoryEnabled` | `false` | Members can't install from the directory, including the extensions you uploaded, and the ones they installed from it stop getting updates. While the allowlist is off, they can install an `.mcpb` file they have |
| `isDesktopExtensionSignatureRequired` | `true` | Members can't install an unsigned extension, and see "This extension isn't signed. Ask your administrator to allow it or install a signed version." Unsigned extensions they already have keep working |
| [`developerModeEnabled`](/docs/third-party/claude-desktop/configuration#developermodeenabled) | `false` | The app’s developer tools and the option to install an unpacked extension are unavailable. Unpacked extensions that are already installed keep working |

While none of these keys is set on a computer that signs in to claude.ai, your organization settings decide what members can install there, and unsigned extensions are allowed. For members to install what you upload, don't set either of the first two keys to `false`, and sign your extension if you set the third key to `true`.

Check [Deploy the Claude Desktop policy](/docs/cowork/hipaa-setup#deploy-the-claude-desktop-policy) for a sample profile, copying only the extension key, and [Enterprise configuration](https://support.claude.com/en/articles/12622667-enterprise-configuration) for how to deliver keys with your device management tool.

### Confirm that extensions are off on a computer

After you set `isDesktopExtensionEnabled` to `false`, check a managed computer. If your organization [blocks all extensions](#block-all-desktop-extensions), you see the same message with or without the key, so [generate a diagnostic report](/docs/cowork/hipaa-setup#confirm-the-claude-desktop-policy-loaded) instead. To check:

**1. Restart Claude Desktop**

Quit Claude Desktop on that computer and open it again.

**2. Open the Extensions page**

In a browser on that computer, open the [**Extensions** page in **Settings**](https://claude.ai/desktop/settings/desktop/extensions). Claude Desktop shows "Extensions are disabled on this device".

## Next steps

* [Build a desktop extension with MCPB](/docs/connectors/building/mcpb): package a local MCP server as an `.mcpb` file
* [Manage plugins for your organization](/docs/plugins/admin): control the plugins members can install